---
name: xlsx
description: "Comprehensive spreadsheet creation, editing, and analysis with support for formulas, formatting, data analysis, and visualization. When Claude needs to work with spreadsheets (.xlsx, .xlsm, .csv, .tsv, etc) for: (1) Creating new spreadsheets with formulas and formatting, (2) Reading or analyzing data, (3) Modify existing spreadsheets while preserving formulas, (4) Data analysis and visualization in spreadsheets, or (5) Recalculating formulas"
license: Proprietary. LICENSE.txt has complete terms
---

# Requirements for Outputs

## All Excel files

### Zero Formula Errors
- Every Excel model MUST be delivered with ZERO formula errors (#REF!, #DIV/0!, #VALUE!, #N/A, #NAME?)

### Preserve Existing Templates (when updating templates)
- Study and EXACTLY match existing format, style, and conventions when modifying files
- Never impose standardized formatting on files with established patterns
- Existing template conventions ALWAYS override these guidelines

## Financial models

### Color Coding Standards
Unless otherwise stated by the user or existing template

#### Industry-Standard Color Conventions
- **Blue text (RGB: 0,0,255)**: Hardcoded inputs, and numbers users will change for scenarios
- **Black text (RGB: 0,0,0)**: ALL formulas and calculations
- **Green text (RGB: 0,128,0)**: Links pulling from other worksheets within same workbook
- **Red text (RGB: 255,0,0)**: External links to other files
- **Yellow background (RGB: 255,255,0)**: Key assumptions needing attention or cells that need to be updated

### Number Formatting Standards

#### Required Format Rules
- **Years**: Format as text strings (e.g., "2024" not "2,024")
- **Currency**: Use $#,##0 format; ALWAYS specify units in headers ("Revenue ($mm)")
- **Zeros**: Use number formatting to make all zeros "-", including percentages (e.g., "$#,##0;($#,##0);-")
- **Percentages**: Default to 0.0% format (one decimal)
- **Multiples**: Format as 0.0x for valuation multiples (EV/EBITDA, P/E)
- **Negative numbers**: Use parentheses (123) not minus -123

### Formula Construction Rules

#### Assumptions Placement
- Place ALL assumptions (growth rates, margins, multiples, etc.) in separate assumption cells
- Use cell references instead of hardcoded values in formulas
- Example: Use =B5*(1+$B$6) instead of =B5*1.05

#### Formula Error Prevention
- Verify all cell references are correct
- Check for off-by-one errors in ranges
- Ensure consistent formulas across all projection periods
- Test with edge cases (zero values, negative numbers)
- Verify no unintended circular references

#### Documentation Requirements for Hardcodes
- Comment or in cells beside (if end of table). Format: "Source: [System/Document], [Date], [Specific Reference], [URL if applicable]"
- Examples:
  - "Source: Company 10-K, FY2024, Page 45, Revenue Note, [SEC EDGAR URL]"
  - "Source: Company 10-Q, Q2 2025, Exhibit 99.1, [SEC EDGAR URL]"
  - "Source: Bloomberg Terminal, 8/15/2025, AAPL US Equity"
  - "Source: FactSet, 8/20/2025, Consensus Estimates Screen"

# XLSX creation, editing, and analysis

## Overview

A user may ask you to create, edit, or analyze the contents of an .xlsx file. You have different tools and workflows available for different tasks.

## Important Requirements

**LibreOffice Required for Formula Recalculation**: You can assume LibreOffice is installed for recalculating formula values using the `recalc.py` script. The script automatically configures LibreOffice on first run

## Reading and analyzing data

### Data analysis with pandas
For data analysis, visualization, and basic operations, use **pandas** which provides powerful data manipulation capabilities:

```python
import pandas as pd

# Read Excel
df = pd.read_excel('file.xlsx')  # Default: first sheet
all_sheets = pd.read_excel('file.xlsx', sheet_name=None)  # All sheets as dict

# Analyze
df.head()      # Preview data
df.info()      # Column info
df.describe()  # Statistics

# Write Excel
df.to_excel('output.xlsx', index=False)
```

## Excel File Workflows

## CRITICAL: Use Formulas, Not Hardcoded Values

**Always use Excel formulas instead of calculating values in Python and hardcoding them.** This ensures the spreadsheet remains dynamic and updateable.

### ❌ WRONG - Hardcoding Calculated Values
```python
# Bad: Calculating in Python and hardcoding result
total = df['Sales'].sum()
sheet['B10'] = total  # Hardcodes 5000

# Bad: Computing growth rate in Python
growth = (df.iloc[-1]['Revenue'] - df.iloc[0]['Revenue']) / df.iloc[0]['Revenue']
sheet['C5'] = growth  # Hardcodes 0.15

# Bad: Python calculation for average
avg = sum(values) / len(values)
sheet['D20'] = avg  # Hardcodes 42.5
```

### ✅ CORRECT - Using Excel Formulas
```python
# Good: Let Excel calculate the sum
sheet['B10'] = '=SUM(B2:B9)'

# Good: Growth rate as Excel formula
sheet['C5'] = '=(C4-C2)/C2'

# Good: Average using Excel function
sheet['D20'] = '=AVERAGE(D2:D19)'
```

This applies to ALL calculations - totals, percentages, ratios, differences, etc. The spreadsheet should be able to recalculate when source data changes.

## Common Workflow
1. **Choose tool**: pandas for data, openpyxl for formulas/formatting
2. **Create/Load**: Create new workbook or load existing file
3. **Modify**: Add/edit data, formulas, and formatting
4. **Save**: Write to file
5. **Recalculate formulas (MANDATORY IF USING FORMULAS)**: Use the recalc.py script
   ```bash
   python recalc.py output.xlsx
   ```
6. **Verify and fix any errors**: 
   - The script returns JSON with error details
   - If `status` is `errors_found`, check `error_summary` for specific error types and locations
   - Fix the identified errors and recalculate again
   - Common errors to fix:
     - `#REF!`: Invalid cell references
     - `#DIV/0!`: Division by zero
     - `#VALUE!`: Wrong data type in formula
     - `#NAME?`: Unrecognized formula name

### Creating new Excel files

```python
# Using openpyxl for formulas and formatting
from openpyxl import Workbook
from openpyxl.styles import Font, PatternFill, Alignment

wb = Workbook()
sheet = wb.active

# Add data
sheet['A1'] = 'Hello'
sheet['B1'] = 'World'
sheet.append(['Row', 'of', 'data'])

# Add formula
sheet['B2'] = '=SUM(A1:A10)'

# Formatting
sheet['A1'].font = Font(bold=True, color='FF0000')
sheet['A1'].fill = PatternFill('solid', start_color='FFFF00')
sheet['A1'].alignment = Alignment(horizontal='center')

# Column width
sheet.column_dimensions['A'].width = 20

wb.save('output.xlsx')
```

### Editing existing Excel files

```python
# Using openpyxl to preserve formulas and formatting
from openpyxl import load_workbook

# Load existing file
wb = load_workbook('existing.xlsx')
sheet = wb.active  # or wb['SheetName'] for specific sheet

# Working with multiple sheets
for sheet_name in wb.sheetnames:
    sheet = wb[sheet_name]
    print(f"Sheet: {sheet_name}")

# Modify cells
sheet['A1'] = 'New Value'
sheet.insert_rows(2)  # Insert row at position 2
sheet.delete_cols(3)  # Delete column 3

# Add new sheet
new_sheet = wb.create_sheet('NewSheet')
new_sheet['A1'] = 'Data'

wb.save('modified.xlsx')
```

## Recalculating formulas

Excel files created or modified by openpyxl contain formulas as strings but not calculated values. Use the provided `recalc.py` script to recalculate formulas:

```bash
python recalc.py <excel_file> [timeout_seconds]
```

Example:
```bash
python recalc.py output.xlsx 30
```

The script:
- Automatically sets up LibreOffice macro on first run
- Recalculates all formulas in all sheets
- Scans ALL cells for Excel errors (#REF!, #DIV/0!, etc.)
- Returns JSON with detailed error locations and counts
- Works on both Linux and macOS

## Formula Verification Checklist

Quick checks to ensure formulas work correctly:

### Essential Verification
- [ ] **Test 2-3 sample references**: Verify they pull correct values before building full model
- [ ] **Column mapping**: Confirm Excel columns match (e.g., column 64 = BL, not BK)
- [ ] **Row offset**: Remember Excel rows are 1-indexed (DataFrame row 5 = Excel row 6)

### Common Pitfalls
- [ ] **NaN handling**: Check for null values with `pd.notna()`
- [ ] **Far-right columns**: FY data often in columns 50+ 
- [ ] **Multiple matches**: Search all occurrences, not just first
- [ ] **Division by zero**: Check denominators before using `/` in formulas (#DIV/0!)
- [ ] **Wrong references**: Verify all cell references point to intended cells (#REF!)
- [ ] **Cross-sheet references**: Use correct format (Sheet1!A1) for linking sheets

### Formula Testing Strategy
- [ ] **Start small**: Test formulas on 2-3 cells before applying broadly
- [ ] **Verify dependencies**: Check all cells referenced in formulas exist
- [ ] **Test edge cases**: Include zero, negative, and very large values

### Interpreting recalc.py Output
The script returns JSON with error details:
```json
{
  "status": "success",           // or "errors_found"
  "total_errors": 0,              // Total error count
  "total_formulas": 42,           // Number of formulas in file
  "error_summary": {              // Only present if errors found
    "#REF!": {
      "count": 2,
      "locations": ["Sheet1!B5", "Sheet1!C10"]
    }
  }
}
```

## Best Practices

### Library Selection
- **pandas**: Best for data analysis, bulk operations, and simple data export
- **openpyxl**: Best for complex formatting, formulas, and Excel-specific features

### Working with openpyxl
- Cell indices are 1-based (row=1, column=1 refers to cell A1)
- Use `data_only=True` to read calculated values: `load_workbook('file.xlsx', data_only=True)`
- **Warning**: If opened with `data_only=True` and saved, formulas are replaced with values and permanently lost
- For large files: Use `read_only=True` for reading or `write_only=True` for writing
- Formulas are preserved but not evaluated - use recalc.py to update values

### Working with pandas
- Specify data types to avoid inference issues: `pd.read_excel('file.xlsx', dtype={'id': str})`
- For large files, read specific columns: `pd.read_excel('file.xlsx', usecols=['A', 'C', 'E'])`
- Handle dates properly: `pd.read_excel('file.xlsx', parse_dates=['date_column'])`

## Code Style Guidelines
**IMPORTANT**: When generating Python code for Excel operations:
- Write minimal, concise Python code without unnecessary comments
- Avoid verbose variable names and redundant operations
- Avoid unnecessary print statements

**For Excel files themselves**:
- Add comments to cells with complex formulas or important assumptions
- Document data sources for hardcoded values
- Include notes for key calculations and model sections